Claude Academy
AI Fluency
Products
Resources
Search
Loading
AI Fluency
Products
Resources
Courses
Quiz 1 of 1 · Model Context Protocol: Advanced Topics
Assessment on MCP concepts
Academy
/
Courses
/
Model Context Protocol: Advanced Topics
Model Context Protocol: Advanced Topics
Assessment on MCP concepts
Quiz
8 min
Loading
Previous lesson
State and the StreamableHTTP transport
Up next
Completion badge
Quiz 1 of 1 · Model Context Protocol: Advanced Topics
Assessment on MCP concepts
Core MCP features
Sampling
Sampling walkthrough
Log and progress notifications
Notifications walkthrough
Roots
Roots walkthrough
Transports and communication
JSON message types
The STDIO transport
The StreamableHTTP transport
StreamableHTTP in depth
State and the StreamableHTTP transport
Assessment and next steps
Assessment on MCP concepts
Quiz
Completion badge