Loading

MCP (Model Context Protocol) uses JSON messages to handle communication between clients and servers. Understanding these message types is crucial for working with MCP, especially when dealing with different transport methods like the streamable HTTP transport.

Message Format

All MCP communication happens through JSON messages. Each message type serves a specific purpose - whether it's calling a tool, listing available resources, or sending notifications about system events.

Here's a typical example: when Claude needs to call a tool provided by an MCP server, the client sends a "Call Tool Request" message. The server processes this request, runs the tool, and responds with a "Call Tool Result" message containing the output.

MCP Specification

The complete list of message types is defined in the official MCP specification repository on GitHub. This specification is separate from the various SDK repositories (like Python or TypeScript SDKs) and serves as the authoritative source for how MCP should work.

The message types are written in TypeScript for convenience - not because they're executed as TypeScript code, but because TypeScript provides a clear way to describe data structures and types.

Message Categories

MCP messages fall into two main categories:

Request-Result Messages

These messages always come in pairs. You send a request and expect to get a result back:

  • Call Tool Request → Call Tool Result
  • List Prompts Request → List Prompts Result
  • Read Resource Request → Read Resource Result
  • Initialize Request → Initialize Result

Notification Messages

These are one-way messages that inform about events but don't require a response:

  • Progress Notification - Updates on long-running operations
  • Logging Message Notification - System log messages
  • Tool List Changed Notification - When available tools change
  • Resource Updated Notification - When resources are modified

Client vs Server Messages

The MCP specification organizes messages by who sends them:

Client messages include requests that clients send to servers (like tool calls) and notifications that clients might send.

Server messages include requests that servers send to clients and notifications that servers broadcast.

Why This Matters

Understanding that servers can send messages to clients is particularly important when working with different transport methods. Some transports, like the streamable HTTP transport, have limitations on which types of messages can flow in which directions.

The key insight is that MCP is designed as a bidirectional protocol - both clients and servers can initiate communication. This becomes crucial when you need to choose the right transport method for your specific use case.