Loading
Loading

Logging and progress notifications are simple to implement but make a huge difference in user experience when working with MCP servers. They help users understand what's happening during long-running operations instead of wondering if something has broken.

When Claude calls a tool that takes time to complete - like researching a topic or processing data - users typically see nothing until the operation finishes. This can be frustrating because they don't know if the tool is working or has stalled.

With logging and progress notifications enabled, users get real-time feedback showing exactly what's happening behind the scenes. They can see progress bars, status messages, and detailed logs as the operation runs.

How It Works

In the Python MCP SDK, logging and progress notifications work through the Context argument that's automatically provided to your tool functions. This context object gives you methods to communicate back to the client during execution.

python
@mcp.tool(
    name="research",
    description="Research a given topic"
)
async def research(
    topic: str = Field(description="Topic to research"),
    *,
    context: Context
):
    await context.info("About to do research...")
    await context.report_progress(20, 100)
    sources = await do_research(topic)

    await context.info("Writing report...")
    await context.report_progress(70, 100)
    results = await generate_report(sources)

    return results

The key methods you'll use are:

  • context.info() - Send log messages to the client
  • context.report_progress() - Update progress with current and total values

Client-Side Implementation

On the client side, you need to set up callback functions to handle these notifications. The server emits these messages, but it's up to your client application to decide how to present them to users.

python
async def logging_callback(params: LoggingMessageNotificationParams):
    print(params.data)

async def print_progress_callback(
    progress: float, total: float | None, message: str | None
):
    if total is not None:
        percentage = (progress / total) * 100
        print(f"Progress: {progress}/{total} ({percentage:.1f}%)")
    else:
        print(f"Progress: {progress}")

async def run():
    async with stdio_client(server_params) as (read, write):
        async with ClientSession(
            read,
            write,
            logging_callback=logging_callback
        ) as session:
            await session.initialize()

            await session.call_tool(
                name="add",
                arguments={"a": 1, "b": 3},
                progress_callback=print_progress_callback,
            )

You provide the logging callback when creating the client session, and the progress callback when making individual tool calls. This gives you flexibility to handle different types of notifications appropriately.

Presentation Options

How you present these notifications depends on your application type:

  • CLI applications - Simply print messages and progress to the terminal
  • Web applications - Use WebSockets, server-sent events, or polling to push updates to the browser
  • Desktop applications - Update progress bars and status displays in your UI

Remember that implementing these notifications is entirely optional. You can choose to ignore them completely, show only certain types, or present them however makes sense for your application. They're purely user experience enhancements to help users understand what's happening during long-running operations.