Claude Academy
AI Fluency
Products
Resources
Search
Loading
AI Fluency
Products
Resources
Courses
Lesson 4 of 11 · Model Context Protocol: Advanced Topics
Notifications walkthrough
Academy
/
Courses
/
Model Context Protocol: Advanced Topics
Model Context Protocol: Advanced Topics
Notifications walkthrough
Lesson 4
15 min
Loading
Previous lesson
Log and progress notifications
Next lesson
Roots
Lesson 4 of 11 · Model Context Protocol: Advanced Topics
Notifications walkthrough
Core MCP features
Sampling
Sampling walkthrough
Log and progress notifications
Notifications walkthrough
Roots
Roots walkthrough
Transports and communication
JSON message types
The STDIO transport
The StreamableHTTP transport
StreamableHTTP in depth
State and the StreamableHTTP transport
Assessment and next steps
Assessment on MCP concepts
Quiz
Completion badge