Loading
Loading

Roots are a way to grant MCP servers access to specific files and folders on your local machine. Think of them as a permission system that says "Hey, MCP server, you can access these files" - but they do much more than just grant permission.

The Problem Roots Solve

Without roots, you'd run into a common issue. Imagine you have an MCP server with a video conversion tool that takes a file path and converts an MP4 to MOV format.

Diagram titled "If roots didn't exist...": an MCP server exposes a convert_video tool that converts a .mp4 video file to .mov and requires a path to a video file on the local machine

When a user asks Claude to "convert biking.mp4 to mov format", Claude would call the tool with just the filename. But here's the problem - Claude has no way to search through your entire file system to find where that file actually lives.

A chat where the user says "Convert biking.mp4 to mov format" next to a local filesystem tree with Movies, Documents, and Photos folders; biking.mp4 is highlighted deep inside Movies/Sports, a location Claude can't see

Your file system might be complex with files scattered across different directories. The user knows the biking.mp4 file is in their Movies folder, but Claude doesn't have that context.

You could solve this by requiring users to always provide full paths, but that's not very user-friendly. Nobody wants to type out complete file paths every time.

Roots in Action

Here's how the workflow changes with roots:

  1. User asks to convert a video file
  2. Claude calls list_roots to see what directories it can access
  3. Claude calls read_dir on accessible directories to find the file
  4. Once found, Claude calls the conversion tool with the full path

This happens automatically - users can still just say "convert biking.mp4" without providing full paths.

Security and Boundaries

Roots also provide security by limiting access. If you only grant access to your Desktop folder, the MCP server cannot access files in other locations like Documents or Downloads.

When Claude tries to access a file outside the approved roots, it gets an error and can inform the user that the file isn't accessible from the current server configuration.

Implementation Details

The MCP SDK doesn't automatically enforce root restrictions - you need to implement this yourself. A typical pattern is to create a helper function like is_path_allowed() that:

  • Takes a requested file path
  • Gets the list of approved roots
  • Checks if the requested path falls within one of those roots
  • Returns true/false for access permission

You then call this function in any tool that accesses files or directories before performing the actual file operation.

Key Benefits

  • User-friendly - Users don't need to provide full file paths
  • Focused search - Claude only looks in approved directories, making file discovery faster
  • Security - Prevents accidental access to sensitive files outside approved areas
  • Flexibility - You can provide roots through tools or inject them directly into prompts

Roots make MCP servers both more powerful and more secure by giving Claude the context it needs to find files while maintaining clear boundaries around what it can access.