Claude Academy
AI Fluency
Products
Resources
Search
Loading
AI Fluency
Products
Resources
Courses
Lesson 6 of 11 · Model Context Protocol: Advanced Topics
Roots walkthrough
Academy
/
Courses
/
Model Context Protocol: Advanced Topics
Model Context Protocol: Advanced Topics
Roots walkthrough
Lesson 6
15 min
Loading
Previous lesson
Roots
Next lesson
JSON message types
Lesson 6 of 11 · Model Context Protocol: Advanced Topics
Roots walkthrough
Core MCP features
Sampling
Sampling walkthrough
Log and progress notifications
Notifications walkthrough
Roots
Roots walkthrough
Transports and communication
JSON message types
The STDIO transport
The StreamableHTTP transport
StreamableHTTP in depth
State and the StreamableHTTP transport
Assessment and next steps
Assessment on MCP concepts
Quiz
Completion badge