Loading
Loading

Sampling allows a server to access a language model like Claude through a connected MCP client. Instead of the server directly calling Claude, it asks the client to make the call on its behalf. This shifts the responsibility and cost of text generation from the server to the client.

The Problem Sampling Solves

Imagine you have an MCP server with a research tool that fetches information from Wikipedia. After gathering all that data, you need to summarize it into a coherent report. You have two options:

Sequence diagram of Option 1: the MCP server is given direct access to Claude, so after the research tool fetches Wikipedia results the server itself asks Claude to summarize them

Option 1: Give the MCP server direct access to Claude. The server would need its own API key, handle authentication, manage costs, and implement all the Claude integration code. This works but adds significant complexity.

Sequence diagram of Option 2: the MCP server generates a prompt and asks the MCP client "Could you call Claude for me?", the client calls Claude on the server's behalf and returns the results of the call

Option 2: Use sampling. The server generates a prompt and asks the client "Could you call Claude for me?" The client, which already has a connection to Claude, makes the call and returns the results.

How Sampling Works

The flow is straightforward:

  • Server completes its work (like fetching Wikipedia articles)
  • Server creates a prompt asking for text generation
  • Server sends a sampling request to the client
  • Client calls Claude with the provided prompt
  • Client returns the generated text to the server
  • Server uses the generated text in its response

Benefits of Sampling

  • Reduces server complexity: The server doesn't need to integrate with language models directly
  • Shifts cost burden: The client pays for token usage, not the server
  • No API keys needed: The server doesn't need credentials for Claude
  • Perfect for public servers: You don't want a public server racking up AI costs for every user

Implementation

Setting up sampling requires code on both sides:

Server Side

In your tool function, use the create_message function to request text generation:

python
@mcp.tool()
async def summarize(text_to_summarize: str, ctx: Context):
    prompt = f"""
    Please summarize the following text:
    {text_to_summarize}
    """

    result = await ctx.session.create_message(
        messages=[
            SamplingMessage(
                role="user",
                content=TextContent(
                    type="text",
                    text=prompt
                )
            )
        ],
        max_tokens=4000,
        system_prompt="You are a helpful research assistant",
    )

    if result.content.type == "text":
        return result.content.text
    else:
        raise ValueError("Sampling failed")

Client Side

Create a sampling callback that handles the server's requests:

python
async def sampling_callback(
    context: RequestContext, params: CreateMessageRequestParams
):
    # Call Claude using the Anthropic SDK
    text = await chat(params.messages)

    return CreateMessageResult(
        role="assistant",
        model=model,
        content=TextContent(type="text", text=text),
    )

Then pass this callback when initializing your client session:

python
async with ClientSession(
    read,
    write,
    sampling_callback=sampling_callback
) as session:
    await session.initialize()

When to Use Sampling

Sampling is most valuable when building publicly accessible MCP servers. You don't want random users generating unlimited text at your expense. By using sampling, each client pays for their own AI usage while still benefiting from your server's functionality.

The technique essentially moves the AI integration complexity from your server to the client, which often already has the necessary connections and credentials in place.