Claude Academy
Explore
All resources
Search
Loading
Explore
All resources
Browse
Lesson 2 of 11 · Model Context Protocol: Advanced Topics
Sampling walkthrough
Academy
/
Courses
/
Model Context Protocol: Advanced Topics
Model Context Protocol: Advanced Topics
Sampling walkthrough
Lesson 2
15 min
Loading
Previous lesson
Sampling
Next lesson
Log and progress notifications
Lesson 2 of 11 · Model Context Protocol: Advanced Topics
Sampling walkthrough
Core MCP features
Sampling
Sampling walkthrough
Log and progress notifications
Notifications walkthrough
Roots
Roots walkthrough
Transports and communication
JSON message types
The STDIO transport
The StreamableHTTP transport
StreamableHTTP in depth
State and the StreamableHTTP transport
Assessment and next steps
Assessment on MCP concepts
Quiz
Completion badge