Loading
Loading

The stateless_http and json_response flags in MCP servers control fundamental aspects of how your server behaves. Understanding when and why to use them is crucial, especially if you're planning to scale your server or deploy it in production.

When You Need Stateless HTTP

Imagine you build an MCP server that becomes popular. Initially, you might have just a few clients connecting to a single server instance:

Three MCP clients, one labeled "You" and two labeled "Someone else", all connecting to one MCP server on a remote machine.

As your server grows, you might have thousands of clients trying to connect. Running a single server instance won't scale to handle all that traffic:

Three MCP clients, yours and two others, plus 99999 other people, all connecting to one MCP server on a remote machine.

The typical solution is horizontal scaling - running multiple server instances behind a load balancer:

Three MCP clients, yours and two others, all route through one load balancer that distributes to three MCP servers.

But here's where things get complicated. Remember that MCP clients need two separate connections:

  • A GET SSE connection for receiving server-to-client requests
  • POST requests for calling tools and receiving responses

A "GET SSE Response" arrow from one of two MCP servers up to the MCP client, with the load balancer between them.

With a load balancer, these requests might get routed to different server instances. If your tool needs to use Claude (through sampling), the server handling the POST request would need to coordinate with the server handling the GET SSE connection. This creates a complex coordination problem between servers.

One MCP client, two servers: GET SSE Response from one, POST SSE Response with Create Message Request and Call Tool Result.

How Stateless HTTP Solves This

Setting stateless_http=True eliminates this coordination problem, but with significant trade-offs:

FastMCP constructor with the stateless_http=True and json_response=True arguments, each tied to the trade-offs listed below.

When stateless HTTP is enabled:

  • Clients don't get session IDs - the server can't track individual clients
  • No server-to-client requests - the GET SSE pathway becomes unavailable
  • No sampling - can't use Claude or other AI models
  • No progress reports - can't send progress updates during long operations
  • No subscriptions - can't notify clients about resource updates

However, there's one benefit: client initialization is no longer required. Clients can make requests directly without the initial handshake process.

Diagram with a solid POST SSE Response arrow from the MCP client to the server and a dashed grey GET SSE Response arrow back.

Understanding JSON Response

The json_response=True flag is simpler - it just disables streaming for POST request responses. Instead of getting multiple SSE messages as a tool executes, you get only the final result as plain JSON.

With streaming disabled:

  • No intermediate progress messages
  • No log statements during execution
  • Just the final tool result

When to Use These Flags

Use stateless HTTP when:

  • You need horizontal scaling with load balancers
  • You don't need server-to-client communication
  • Your tools don't require AI model sampling
  • You want to minimize connection overhead

Use JSON response when:

  • You don't need streaming responses
  • You prefer simpler, non-streaming HTTP responses
  • You're integrating with systems that expect plain JSON

Development vs Production

If you're developing locally with standard I/O transport but planning to deploy with HTTP transport, test with the same transport you'll use in production. The behavior differences between stateful and stateless modes can be significant, and it's better to catch any issues during development rather than after deployment.

These flags fundamentally change how your MCP server operates, so choose them based on your specific scaling and functionality requirements.