Loading
Loading

MCP clients and servers communicate by exchanging JSON messages, but how do these messages actually get transmitted? The communication channel used is called a transport, and there are several ways to implement this - from HTTP requests to WebSockets to even writing JSON on a postcard (though that last one isn't recommended for production use).

The Stdio Transport

When you're first developing an MCP server or client, the most commonly used transport is the stdio transport. This approach is straightforward: the client launches the MCP server as a subprocess and communicates through standard input and output streams.

Diagram of the stdio transport: an MCP client sends messages to an MCP server through the server's stdin, and the server sends messages back through stdout; either side can send a message at any time, and it only works when both run on the same machine

Here's how it works:

  • Client sends messages to the server using the server's stdin
  • Server responds by writing to stdout
  • Either the server or client can send a message at any time
  • Only works when client and server run on the same machine

Seeing Stdio in Action

You can actually test an MCP server directly from your terminal without writing a separate client. When you run a server with uv run server.py, it listens to stdin and writes responses to stdout. This means you can paste JSON messages directly into your terminal and see the server's responses immediately.

The terminal output shows the complete message exchange, including example messages for initialization and tool calls.

MCP Connection Sequence

Every MCP connection must start with a specific three-message handshake:

Sequence diagram of the MCP handshake: the client sends an Initialize Request to the server, the server replies with an Initialize Result, then the client sends an Initialized Notification for which no result comes back

  1. Initialize Request - Client sends this first
  2. Initialize Result - Server responds with capabilities
  3. Initialized Notification - Client confirms (no response expected)

Only after this handshake can you send other requests like tool calls or prompt listings.

Message Types and Flow

MCP supports various message types that flow in both directions:

Chart of MCP message types between client and server: client-initiated request/result pairs like Call Tool Request → Call Tool Result, server-initiated pairs like Create Message Request and List Roots Request, plus one-way notifications from each side that don't require a response

The key insight is that some messages require responses (requests → results) while others don't (notifications). Both client and server can initiate communication at any time.

Four Communication Scenarios

With any transport, you need to handle four different communication patterns:

Diagram titled "How can we implement each of these with stdio?" listing four patterns - initial request from client to server, response from server to client, initial request from server to client, and response from client to server - next to an MCP client connected to an MCP server's stdin and stdout

  • Client → Server request: Client writes to stdin
  • Server → Client response: Server writes to stdout
  • Server → Client request: Server writes to stdout
  • Client → Server response: Client writes to stdin

The beauty of stdio transport is its simplicity - either party can initiate communication at any time using these two channels.

Why This Matters

Understanding stdio transport is crucial because it represents the "ideal" case where bidirectional communication is seamless. When we move to other transports like HTTP, we'll encounter limitations where the server cannot always initiate requests to the client. The stdio transport serves as our baseline for understanding what full MCP communication looks like before we tackle the constraints of other transport methods.

For development and testing, stdio transport is perfect. For production deployments where client and server need to run on different machines, you'll need to consider other transport options with their own trade-offs.